# Dispatch has been retired
Source: https://claude.com/docs/cowork/guide/dispatch

Dispatch has been retired. Your Dispatch memory and chats don't move unless you choose to move them.

Dispatch was a limited beta feature that let you message Claude from your phone and have it work on your computer. Dispatch has been retired.

Your Dispatch memory and chats don't move unless you choose to move them. To learn how to keep your Dispatch memory and chats, and where to work next, see [What happened to Dispatch in Claude Cowork](https://support.claude.com/en/articles/13947068).