# Network access for shell commands
Source: https://claude.com/docs/cowork/guide/network-access

Which hosts the shell commands in a Cowork task can reach, and what works on package registries and GitHub.

When a Cowork task runs on your computer, Claude runs its shell commands in a virtual machine (VM). Your network settings decide which hosts those commands can reach. Some of those hosts are download-only in a task.

Some computers can't run a VM. If your organization deploys Claude Desktop with its own model provider, Claude still runs tasks on such a computer, without shell commands.

## What a task can reach

On individual plans, you'll find the settings in **Settings > Capabilities**. When **Use the internet while making files** is on, click **Manage** next to **Allowed websites** to set **Which sites to allow**. On the Free plan, **Use the internet while making files** appears without **Allowed websites**. On Team and Enterprise plans, your admin sets these settings for the whole organization in **Organization settings > Capabilities**, under the names in the table's second column.

| In Settings | In Organization settings | Shell commands can reach |
| - | - | - |
| **Use the internet while making files** is off | **Allow network egress** is off | `anthropic.com` and `claude.com` hosts |
| **Which sites to allow** is **None** | **Domain allowlist** is **None** | Those hosts, plus the domains under **Add a website** or **Additional allowed domains** |
| **Which sites to allow** is **Standard download sites only** | **Domain allowlist** is **Package managers only** | The same, plus common package registries and `github.com` |
| **Which sites to allow** is **Any website** | **Domain allowlist** is **All domains** | Any host, unless your organization applied the [HIPAA configuration](/docs/cowork/hipaa-setup#limit-network-access-for-cowork-shell-commands) |

## Connectors and MCP servers

The network settings on this page don't apply to connectors, desktop extensions, or local Model Context Protocol (MCP) servers. Entering a service's domain in **Add a website** or **Additional allowed domains** doesn't change what any of them can reach. Claude Desktop handles connector requests outside the VM and usually sends them through Anthropic's servers, which contact the service. Desktop extensions and local MCP servers run on your computer, outside the VM, and use your computer's network connection.

MCP servers that a plugin adds, including its connectors, might be an exception. They're usually outside the VM too. In some setups, such as when your organization turns on the `requireCoworkFullVmSandbox` managed setting, Claude might start them in the VM or contact them from the VM. The network settings then apply to that traffic, and a host that isn't allowed is blocked.

On Team and Enterprise plans, your admin manages connectors and desktop extensions in **Organization settings > Connectors**.

If your organization deploys Claude Desktop with its own model provider, Claude Desktop contacts each connector's service directly from your computer and ignores `requireCoworkFullVmSandbox`. For the controls in that case, see [MCP, plugins, skills, and hooks](/docs/third-party/claude-desktop/extensions).

## Download-only hosts

If a task can reach these hosts, it can download from them, but uploads to them are blocked. This doesn't apply when **Which sites to allow** is **Any website**, or when your organization's **Domain allowlist** is **All domains**. To publish or push, [use a terminal on your own computer](#push-or-publish-from-your-own-computer).

| Host | Works | Blocked |
| - | - | - |
| `registry.npmjs.org`, `registry.yarnpkg.com`, `crates.io` | Package installs and `npm audit` | Publishing, unpublishing, and account changes |
| `github.com` | `git clone`, `git fetch`, and `git pull` over HTTPS | `git push`, other uploads, Git LFS, and SSH remotes (`git@github.com:`) |

If your organization deploys Claude Desktop with its own model provider, your admin's [list of allowed hosts](/docs/third-party/claude-desktop/web-tools#web-fetch) replaces these settings. In that case, Claude Desktop doesn't block uploads to these hosts.

These limits aren't a security boundary. Don't rely on them alone to keep data inside the VM.

## What a blocked command shows

The command fails, and its output usually says why. A `git push` prints this line:

```text theme={null}
remote: Cowork blocked this request: only git clone, git fetch and plain downloads from GitHub work here, not git push, other uploads or Git LFS. To push or upload, use a terminal on your own computer.
```

A publish command gets the message below. npm shows only its short form, `403 Package registry is download-only`.

```text theme={null}
Package registries are download-only inside Cowork: publishing, unpublishing and account changes are blocked. Run those commands in a terminal on your own computer.
```

Two errors don't say why. With an SSH remote, `git` reports a closed connection, for both fetch and push. Git LFS reports an `Authorization error`. To clone or fetch from an SSH remote, use its `https://github.com/` URL instead.

## Servers with outdated encryption

Starting January 4, 2027, shell commands might not connect to servers that support only finite field Diffie-Hellman key exchange or DSA keys. PostgreSQL clients, such as `psql`, might connect to those servers without encryption instead. To prevent that, set `sslmode=require` or a stricter value.

For repositories on Azure DevOps or AWS CodeCommit, use `https://` URLs in tasks instead of SSH remotes. For other servers, see how to check and update [SSH and SFTP servers](/docs/third-party/claude-desktop/older-servers#check-an-ssh-or-sftp-server) and [HTTPS servers](/docs/third-party/claude-desktop/older-servers#check-an-https-server). Before restarting an SSH server, run `sshd -t`, because the server won't start with settings that it doesn't support.

## Push or publish from your own computer

Ask Claude to make the changes in a folder you connected to the task. Then open a terminal on your own computer and go to that folder. Review the changes, then commit and push them or run the publish command yourself.

## Related

These pages cover related topics.

* [Organize work with projects](/docs/cowork/guide/projects) for the folders a task can read and write
* [Install plugins](/docs/cowork/guide/plugins) for what a plugin can add to Cowork
* [Cowork overview](/docs/cowork/overview) for an introduction to Cowork