# Install plugins
Source: https://claude.com/docs/cowork/guide/plugins

Add packaged skills, connectors, and agents to Cowork from the plugin marketplace or a file.

A plugin is a package that extends what Claude can do in Cowork. Installing one can add skills, MCP connectors, subagents, commands, or hooks in a single step. Plugins come from the marketplace, from your organization, or from a file you upload.

A plugin you install is saved to your account, so its skills and connectors are also available in chat and in Claude Code. [Plugins](/docs/plugins/overview) covers what each surface loads; this page covers the Cowork side.

To get started, [install a plugin](#install-a-plugin) from **Customize**, or [add a Git repository as a marketplace](#use-a-git-repository-as-a-marketplace) to share plugins without publishing them.

## What a plugin can contain

A plugin can contain any combination of the following components.

| Component | What it adds |
| - | - |
| Skills | Reusable instructions that teach Claude a workflow |
| Connectors | MCP servers that give Claude access to an external service |
| Agents | Specialized subagents Claude can delegate to |
| Hooks | Scripts that run at defined points in a session |

After installing, open the plugin to see what it provides. Skills and agents appear as tabs; connectors and hooks have their own pages.

## Install a plugin

You browse, install, and upload plugins from the **Plugins** page. Open **Customize** in the sidebar, then select **Plugins**.

**1. Browse the marketplace**

Select **Discover** to see available plugins. The default marketplace is
Anthropic's official catalog; you can add other marketplaces by URL.

**2. Install**

Select a plugin and click **Install**. Installing doesn't add or sign you in
to any connector. If the plugin includes connectors, open its **Connectors**
tab afterward to add or connect each one.

**3. Review components**

Open the installed plugin to see its skills, connectors, agents, and hooks.
Select **Disable plugin** to turn the whole plugin off, and connect or
disconnect each connector on its own from the **Connectors** tab.

To install from a file instead, select the upload option on the Plugins page and select the plugin package.

## Use a Git repository as a marketplace

A Git repository that contains plugin packages can serve as a marketplace, which lets you share plugins without publishing to the public catalog. For a marketplace you add yourself, repositories on GitHub, including GitHub Enterprise, are supported, and public repositories on GitLab and Bitbucket also work. To distribute plugins to everyone in a Team or Enterprise organization, an Owner syncs the repository from organization settings instead, as [Manage plugins for your organization](/docs/plugins/admin#add-your-own-plugins) describes.

**1. Add the repository**

On the Plugins page, select **Add marketplace** and enter the repository's
URL. Cowork accepts the standard `https://github.com/owner/repo` form and
the `owner/repo` shorthand for GitHub.

**2. Install plugins from it**

Plugins defined in the repository appear alongside plugins from other
marketplaces. Install them the same way.

Select **Check for updates** on a marketplace to pull the latest plugins from its repository, or turn on **Sync automatically**.

For marketplaces your organization manages, see [Manage plugins for your organization](/docs/plugins/admin), or [MCP, plugins, skills, and hooks](/docs/cowork/3p/extensions) if your organization deploys Claude Desktop with its own model provider.

## Limits

The following are the default limits for plugin packages and marketplaces.

| Limit | Value |
| - | - |
| Plugin package size (uncompressed) | 200 MB |
| Files per plugin package | 20,000 |
| Marketplace repository archive | 512 MB |
| Marketplaces you can add | 25 |
| Plugins per marketplace you add | 1,000 |

Don't use symbolic links in a plugin or skill that you upload, because they're refused or left out. Pack the files that they point to instead.

The in-app skill viewer previews individual files up to 1 MB. Larger files appear in the file list as "too large to preview" but are still available to Claude at runtime.

## Plugins managed by your organization

On Team and Enterprise plans, administrators can require certain plugins for everyone in the organization. Required plugins install automatically and show **This plugin is required by your organization**; you can't remove them.

For how administrators provision plugins, see [Manage plugins for your organization](/docs/plugins/admin).

## Update and remove plugins

Cowork checks for plugin updates from the marketplace they came from. If you've edited a plugin's files locally, Cowork detects the change and warns you before an update would overwrite it.

If your organization deploys Claude Desktop with its own model provider, replacing or editing a plugin that you uploaded keeps the version before it, up to 20 of them. The plugin's **Files** tab lists them, and **Roll back** puts one back in use. Removing the plugin removes its versions, too.

To remove a plugin you installed, open it under **Customize > Plugins** and select **Remove**. You can't remove a plugin marked **This plugin is required by your organization**.

## Next steps

* [Plugins](/docs/plugins/overview): how plugins work across Claude products
* [Manage plugins for your organization](/docs/plugins/admin): administrator provisioning on Team and Enterprise plans
* [Submit a plugin](/docs/plugins/submit): publish your own to the marketplace
* [MCP, plugins, skills, and hooks](/docs/third-party/claude-desktop/extensions): for organizations that deploy Claude Desktop with their own model provider