# Organize work with projects
Source: https://claude.com/docs/cowork/guide/projects

Group folders, instructions, and context into a Cowork project so Claude starts each session with the right setup.

A Cowork project collects everything Claude needs for a recurring area of work: the local folders to read and write, standing instructions, useful links, and a dedicated memory store. When you start a session inside a project, Claude is already set up with that context.

Projects live on your computer. They aren't synced to the cloud or shared with other people.

## What a project holds

Each project bundles the following, and you can change any of it after creation.

| Item | Purpose |
| - | - |
| Description | What the project is for |
| Folders | One or more local folders Claude can read and write inside this project's sessions |
| Instructions | Standing guidance applied to every session in the project |
| Links | Reference URLs (documents, dashboards, repositories) Claude can consult |
| Projects from Chat | Projects you made in Chat (claude.ai) whose knowledge this Cowork project can draw on |
| Memory | A project-scoped memory store that persists across sessions |

## Create a project

Open **Projects** in the left navigation and choose the **+** button to start. You're offered three starting points.

**1. Choose a starting point**

Select **Start from scratch** to create an empty project with a new folder,
**Import a project** to bring an existing claude.ai project into Cowork, or
**Use an existing folder** to point at a folder you already work from.

**2. Name and describe it**

Give the project a name and a short description so you can tell it apart in
the sidebar.

**3. Add folders and instructions**

Attach the local folders Claude should have access to, and write any
standing instructions you want applied to every session.

You can attach more folders, links, or projects from Chat at any time from the project's settings.

If your organization deploys Claude Desktop with its own model provider, it can add ready-made projects to your list. Your copy is yours to change, archive, or delete, and a deleted one doesn't come back. Changes that your organization makes later reach your copy only while you haven't changed its name, description, or instructions.

If a project that you import has the same name as one of yours, you can choose **Merge into existing**. Its sessions then move into your project, and its description, if it came with one, goes below yours. A ready-made project from your organization keeps its own description.

## Work inside a project

Select a project in the sidebar to start a new Cowork session with that project's folders mounted and instructions applied. Files Claude creates land in the project's folders; what Claude learns during the session is saved to the project's memory for next time.

If your organization deploys Claude Desktop with its own model provider, a project remembers the model that you pick in it. Tasks that you start on the project's page start on that model, and your other tasks and chats keep theirs.

If your organization deploys Claude Desktop with its own model provider, Claude can read two more kinds of memory. In a project, it can read what it remembers about you, and in your chats and tasks outside projects, it can read your projects' memory. This sharing is on for every project until you turn it off, including the projects you already have. Claude can't change either memory from there. Claude saves what you tell it rather than its own findings. It's told to save private details, such as your health, your pay, or a card number, only when you ask it to. It also updates a private detail that it already has when you tell it that the detail has changed. If you ask Claude to forget something, it can permanently delete the memory that holds it. In a project, it can delete only from that project's memory. To keep a project's memory apart, open **Memory** on the project's page and turn off **Use account memory**. If your organization has turned on the project coordinator, the switch is in the project's settings, under **Memory**.

If your organization deploys Claude Desktop with its own model provider, Claude can link to your earlier chats. In a chat or task on your computer, ask for a link to a chat that Claude found, and select the link to open that chat.

If your organization deploys Claude Desktop with its own model provider and has turned on the project coordinator, you can comment on a page of a PDF, Word document, or PowerPoint presentation that Claude made in a thread: open the file, click the page where you want a change, and describe the change. A Word document opens as its text: to comment on a page, select **Layout** first. To see what Claude changed in the project's folders, type `/diff` in the thread. When Claude adds to the index of the project's memory or changes it there, the thread says **Updated project memory**. Select it to see what changed. When you have opened a web page from the project's **Files** or from Claude's message and Claude changes it, the new version shows by itself. If you have clicked in the page, it stays as it is, since it may hold something you typed, and the file may be marked **Out of date**. Once Claude is done or waits for your answer, the new version shows after you click or type in the message box. If you typed something in the page, the old version stays instead, with what you typed. In both cases, you can choose **Reload** at any time to see the new version. What you did in the page is then lost.

If your organization deploys Claude Desktop with its own model provider and hasn't turned on the project coordinator, **Files** in a project on your computer shows the pages of Word, Excel, and PowerPoint files once Claude's workspace is set up there.

If your organization deploys Claude Desktop with its own model provider, a chat in a project can read the files in the project's folders. To view a file that Claude read, select it. It opens beside the chat. If your organization has turned on the project coordinator, Claude can also search the web, open web pages, and use your organization's connectors in the project's own chat, under the same settings as in a task. The project's list of scheduled tasks says whether a one-time task's run failed, is still running, or waits for you. With the project coordinator, it also says this about the last run of a repeating task that is on.

In the same organizations, a task on your computer that you start from **New** with a project selected can use the project's files and its folders on your computer. It doesn't get a folder on a network drive (on a Mac, on any other disk), one that is reached through a symbolic link, one that came with an import or that you added in an older version of Claude Desktop until you add it again, or one that doesn't answer in a second or two. The app tells Claude which folders are missing, unless your first message is a command such as `/compact`. If a link or another app has opened New at a project's folder since you started Claude, if a link gave words of your message, or if the folder is one that you have to add again, the task gets that folder and the project's files alone. If two projects share a first folder, it gets the folder alone, and Claude isn't told. To use another folder, add it to the task, or start the task from the project's page. If you remove a folder from the project, scheduled tasks that Claude has set up in the project stop using it too. If it was the first folder of the task, the scheduled task goes on using it. In these organizations, a task that you move into a project can use the files you added to the project, but not the folders you connected to it. It keeps that access if you move it out again.

If your organization deploys Claude Desktop with its own model provider and has set up the GitHub connector, a project can have files from a GitHub repository. On the project's page, add files, choose **GitHub**, and pick a repository, a branch, and the files. Claude Desktop copies the text files among them to your computer. The copies don't update by themselves: choose **Sync now** to get the newest version. If your organization has turned on the project coordinator, projects have neither **GitHub** nor **Sync now**. If you or Claude changed a copy, it stays in the project as a file of its own, and **Sync now** puts the repository's version beside it. If you disconnect GitHub, your organization turns it off, or your GitHub account can no longer open the repository, the copies are removed the next time you open the project's page or Claude starts work in the project. They come back once Claude can open the repository with your account again. If Claude Desktop can't reach GitHub, or its sign-in there has ended, the copies stay. If you export your work, or if your organization changes the organization ID that it sets for the app, the copies come along. In the new place they're ordinary files, and Claude Desktop doesn't ask GitHub about them. To get newer versions there, add the repository again. They come beside the earlier copies. If your work is imported to your organization's server, the copies that nobody has changed go there as ordinary files. Without an import they stay on your computer, and Claude Desktop doesn't say so. A repository's copies stay on your computer if not all of them fit, if you've shared the project there, or if Claude Desktop signs in to the server with a shared key and not as you. Claude Desktop then names the repository. If your organization's server offers the repository under **GitHub** in projects, add it there. Otherwise, upload the files you need. If you add a repository on the server whose copies already went there, delete those copies from the project, because **Sync now** doesn't update them.

A project folder that is reached through a symbolic link isn't mounted if the link sits inside another of the project's folders, or inside a folder that a Cowork task on your task list uses, and leads outside that folder. The session starts without it and the app tells you. Replace it in the project with the actual folder you want.

Cowork can't read or change certain protected folders, even when they are inside a connected folder. Examples are `~/.ssh` and some folders that other apps start programs from. You can't add a protected folder to a session either.

You can't make hard links in a folder connected to a Cowork session, so `ln` without `-s`, `cp -l`, and `git clone --local` fail there. Copy the file instead, and clone without `--local`. `cp -a`, `rsync -H`, and `mv` from outside the folder report an error on a folder that holds hard-linked files, and the copy has only one name of each hard-linked file. Extracting an archive that holds hard links does the same. Use `cp -r`, or `rsync` without `-H`.

When you drag files or folders into a project, individual files are copied into the project's first folder and folders are mounted as additional project folders. A copied file never replaces a file that is already in that folder. A file or folder that is already inside one of the project's folders stays where it is and isn't copied or mounted. If the first folder already has a file with the same name, the copy is saved with a number added to its name, such as `notes (1).txt` for `notes.txt`. If that name and every numbered name up to `notes (19).txt` are already taken, the file isn't copied. If some files or folders can't be added, the app names up to three and counts the rest. If one is a `\\server\share` path, none are added. Claude reads individual files up to 50 MB.

Cowork asks for your permission each time you open a Microsoft Office or OpenDocument file that can contain macros, such as a `.docm`, `.xls`, or `.odt` file. For other files, Cowork asks at most once per task, the first time you open the file in another app.

## Add folders and files from Google Drive

If your organization deploys Claude Desktop with its own model provider, has turned on the project coordinator, and has set up the Google Drive connector, you can add folders and files from Google Drive to a project on your computer. Open **Context** on the project's page, select **+**, and choose **Add a Google Drive folder** or **Add a Google Drive file**. You can also add a folder when you create the project. The project keeps a link to each, not a copy, and Claude opens them with Google Drive.

## Let Claude ask and change settings

If your organization deploys Claude Desktop with its own model provider and has turned on the project coordinator, Claude can put a choice to you as a card in the project. Select an option to answer, or reply in the chat. The first answer counts. Work that doesn't depend on your answer goes on meanwhile.

You can also ask Claude in the project's chat to change the project's instructions or the model that new threads start with. Open threads that follow that model switch too. Claude doesn't pick a model that Claude Desktop knows can't run Auto mode, such as Claude Haiku 4.5. While this chat is in Auto mode, it doesn't pick one that Claude Desktop can't recognize either. You can pick any model in the project's settings. Unless Auto mode is on, Claude shows you each change and saves it once you allow it.

In a thread, you can ask Claude to use another model for that thread. Claude doesn't switch to a model that Claude Desktop knows can't run Auto mode, such as Claude Haiku 4.5. While the thread is in Auto mode, it doesn't switch to a model that Claude Desktop can't recognize either. You can pick any model in the thread yourself.

When a thread asks you something in its reply, you can answer in the project's chat. Claude passes your answer on. If Claude has nothing to add, a line below your answer shows which thread is at work on it. If you edit a message that Claude has already answered and the edit changes nothing, such as a typo, Claude might not reply again. If the message started a thread that is resolved now and whose work was stopped before it was done, your edit waits and goes to the thread with the next message there.

When Claude drafts a message for you on a card, select **Not now** to put the draft aside. With your next message Claude is told not to send it unless you ask for that.

If Claude stops replying in the project's chat, open the project's settings, choose **Advanced**, and then choose **Restart** next to **Restart Claude**. Claude begins a new conversation and sees which steps it had already taken, so that it doesn't repeat them.

When a thread makes or changes a document that lives elsewhere, such as a Google Doc, you get a card with a link to it. The document is also listed under **Context**.

After a thread's report, Claude in the project's chat can go on by itself: it starts the next thread or writes to one that is there. It doesn't ask you first, unless your organization has turned off Auto mode. Each thread asks you about its own steps as its permission mode says.

If your organization has set up the GitHub connector, a thread follows the pull requests that it opened. When a reviewer comments, a check fails, or the pull request is merged or closed, Claude goes on with the work in that thread while Claude Desktop is open, and can push changes without asking you first if the thread's permission mode lets it. To follow a pull request only when you ask, open **Settings**, choose **Claude Code**, and turn off **Auto-fix pull requests**. If you've never used that switch, it can show as off while threads follow their pull requests. Then turn it on and off again. If your organization is set up for HIPAA, threads follow only once you've turned the switch on, or when you ask. If your organization has turned off the Code tab, there's no such switch, but you can ask Claude in the thread to stop. Pull requests that a thread already follows stay followed until you ask Claude to stop. After you press **Stop** in a thread, news of them waits until you or the project's chat writes in that thread again. **Stop** in the project's chat does the same for each thread that began with a message of yours. After you delete a message in a thread, news waits until you write a message there yourself.

When you reach a spend limit that your organization set in its Claude apps gateway, a card in the chat says so, and a notice above the message box lets you ask for more.

When a thread's work is done, Claude marks the thread as resolved. You can reopen it from its menu, and it opens by itself when there is something new in it.

When a thread needs your approval, its card in the project says what Claude wants to do, and you can answer there. A few requests open the task first, because only the task's own card shows everything that you would allow. An example is a request for an artifact that can use your connectors without asking.

## Delete a thread

If your organization deploys Claude Desktop with its own model provider and has turned on the project coordinator, a project has threads. When you delete a thread from its menu in the project, the files that Claude made in it stay with the project, in a folder named after the thread. A file that is already there with the same content isn't added twice, and any other file with a taken name gets a number, such as `costs 2.xlsx`. If the project can't keep the files, for example because one can't be read, the app asks you again before it deletes them with the thread. Some files, such as hidden ones, are renamed in the project, and links to other files are left out. The app tells you after the delete if that happened. If one of the thread's files is open in another program, the delete can fail after the files were kept, and then you don't get that notice.

When you delete a thread from anywhere else, such as **Recents**, the files that Claude saved outside your folders are deleted with it. The app tells you so before it deletes them. **Free up space** in Settings deletes threads too. In most cases, it first keeps their files with the project, and it leaves a thread alone if its files can't be kept just then. It doesn't tell you if some files were left out. While the project coordinator is off or can't run, for example because your organization has turned projects off, it deletes the files with the thread. So copy the files you need first.

## Start from Claude's suggestions

If your organization deploys Claude Desktop with its own model provider and has turned on the project coordinator, Claude writes first in your first project's chat, unless you write before it does. If the project has a goal, files from your computer, or a linked folder, Claude reads the files, and then suggests up to four pieces of work or asks what it needs to know. If it still has only a name a few seconds later, Claude asks what you'd like to start with. To start a thread on a suggestion, select it. Claude starts none of them by itself. In any project, you can also ask Claude to suggest what to start.

## Pause a project

If your organization deploys Claude Desktop with its own model provider and has turned on the project coordinator, you can pause a project. Open the project's settings, choose **Advanced**, and then choose **Pause project**. Claude stops its work in the project, and its scheduled tasks and reminders wait. When you choose **Resume**, a one-time task whose time passed more than a day ago is turned off instead of running late. A reminder that Claude set in a thread still comes, late. A message that you sent from the project's page goes to Claude when you choose **Resume**. The project tells you about any other message that Claude didn't get, so that you can send it again. Until you send it again, delete it, or write something else, reminders that Claude had already set for itself in that thread wait. One that you asked for waits a day. If Claude in the project's chat was writing to a thread just as you paused the project, Claude learns after **Resume** that its message didn't arrive, and can send it again.

## Get a reminder in the same conversation

If your organization deploys Claude Desktop with its own model provider, you can ask Claude in a task or in a project's thread to remind you of something or to check something later, such as "Remind me at 3 PM to call Dana." At that time, Claude continues in the same conversation. Claude can also set a reminder for itself there, for example to check whether a download has finished. If your organization has turned on the project coordinator, you can also set a reminder from a thread's menu. Claude then reminds you in the project's chat, and its message stands in a box.

A reminder in a task on your computer comes only while Claude Desktop is open. If the app is closed when a reminder is due, the reminder comes after you open the app again. If Claude is waiting for you in that conversation when a reminder is due, for example for an answer to its question, the reminder waits too. If you asked for the reminder yourself, Claude Desktop shows a notification. The reminder comes after you respond to Claude in that conversation. If you archive the task or thread before then, Claude Desktop turns the reminder off. While your organization has scheduled tasks turned off, no reminder comes but one that you set from a thread's menu.

A reminder stays with its task on your computer. An export of your work doesn't include it, and it doesn't come along if your organization moves your work to its own server. Claude Desktop then names the reminders that you asked for, in a notice after the move or on the last screen of an import or export, so that you can ask Claude to set them again. If the app copies your tasks because your organization's ID changed, a reminder in a copy waits until you've sent a message there.

## Cowork projects and claude.ai projects

A Cowork project is not the same thing as a project on claude.ai. They're stored separately and have different capabilities.

| | Cowork project | claude.ai project |
| - | - | - |
| Lives | On your computer only | In your Claude account |
| Holds local folders | Yes | No |
| Shareable with teammates | No | Yes, on Team and Enterprise |

You can link a claude.ai project into a Cowork project so Cowork sessions can draw on its knowledge. Linking doesn't merge them; the claude.ai project stays where it is.

## Archive a project

Archiving removes the project from your list and deletes its metadata (name, instructions, links, memory). It does not touch the local folders you attached; your files stay exactly where they are on disk.

To archive, open the project's menu in the sidebar and choose **Archive**.

If your organization deploys Claude Desktop with its own model provider, archiving keeps the project's name, instructions, links, and memory. To bring the project back, open the **Archived** tab on the Projects page and choose **Unarchive**. If your organization has turned on the project coordinator, you can read the chats and tasks of an archived project, but not continue them until you unarchive it. This also applies to projects that you archived in an earlier version.

## How long a project's chats and tasks stay

If your organization deploys Claude Desktop with its own model provider, it can set a period after which Claude Desktop deletes old chats and tasks. The chats and tasks of a project stay until nobody has used the project for that long. Claude Desktop then deletes them, together with the files that Claude saved in them outside your folders. Artifacts that Claude made in a task stay, and so do a chat's artifacts that you used within that time. While a scheduled task's run is overdue or still going, or after the last run of a scheduled task that is on failed or started without one of its folders, a chat's artifacts stay up to 30 days longer. This doesn't apply to a task in a paused project. Claude Desktop keeps the project with its other files, instructions, and memory. A scheduled task that is on also keeps the project's chats and tasks, unless your organization has turned off scheduled tasks. A reminder that is still to come in one of its tasks or threads keeps them too. The task's own past runs go one by one, by their age, unless the project coordinator is on and can run on your computer.

## Change the storage folder

When you change the storage folder in Settings, Claude Desktop copies your files to the folder you choose. The old folder keeps its files, and projects with a folder there keep using it, so don't delete it while you need them.

If the folder you choose already has a different file with the same name, Claude Desktop moves that file to a subfolder whose name starts with `Replaced files`. Check that subfolder for edits you want to keep before you delete it. Versions released before December 17, 2026 may overwrite the file instead, so choose an empty folder with those versions.

## Related

* [Install plugins](/docs/cowork/guide/plugins) to extend what Claude can do in a project's sessions
* [Cowork overview](/docs/cowork/overview) for how projects relate to sessions