# Keep a folder connected after it's renamed or moved
Source: https://claude.com/docs/cowork/guide/renamed-folders

On macOS, Claude Desktop can find a connected folder at its new location and ask whether to keep it connected to your session.

When you connect a folder on your computer to a session that runs in the cloud, Claude reaches the folder by its location. If the folder is renamed or moved, Claude no longer finds it there. On a Mac with macOS 14 or later, Claude Desktop can find the folder at its new location and ask whether to keep it connected, so you don't have to connect it again. For cloud sessions that Anthropic hosts, the prompt is available in Claude Desktop 6.6395.0 or later. Where your organization hosts sessions on its own servers, it needs a newer version.

## Answer the prompt

The prompt appears in Claude Desktop when Claude next runs a shell command in a session that uses the folder. If your organization hosts sessions on its own servers, the prompt appears instead when Claude can't list, read, or save files in the folder. It shows the folder's new location first, then its old location. Check both before you answer.

* **Keep connected**: Claude can read and modify files at the new location, and run commands that access it, in the session that tried to use the folder. Permission to delete files doesn't carry over. Any other session that uses the folder isn't changed, and asks separately.
* **Not now**: that session won't use the folder until you connect it again. Claude Desktop can ask again after you restart it.

Claude can rename and move folders inside the folders you connect. If you didn't rename or move the folder yourself, and didn't ask Claude to, click **Not now**.

You answer by clicking a button. Pressing Return does nothing, and pressing Escape is the same as **Not now**. If you don't answer within 10 minutes, the prompt closes and the session stays without the folder.

If the Claude Desktop window is minimized or another folder prompt is open, the prompt doesn't appear. Claude Desktop tries again the next time that Claude needs the folder, after at least a minute.

## When Claude Desktop doesn't ask

Claude Desktop asks only when it can tell that the folder is the same one and can show both locations in full. In these cases it doesn't ask, and Claude can't reach the folder:

* You use Windows, Linux, or macOS 13 or earlier.
* You last connected the folder with a version of Claude Desktop that doesn't have this prompt, even if you've updated since.
* The folder moved to another drive or volume or to the Trash, or its drive is disconnected.
* The folder is on a network drive, or on a drive that isn't in a Mac format.
* You connected the folder through a symbolic link, or moved it into a protected folder or one your organization doesn't allow.
* Claude is running a scheduled task, or your organization deploys Claude Desktop with its own model provider and doesn't host sessions on its own servers.
* The folder's old or new location is very long, or has symbols, emoji, or many spaces in it.

To use the folder again, connect it to the session from its new location.

## Related

These pages cover related topics.

* [Organize work with projects](/docs/cowork/guide/projects) for the folders a task can read and write
* [Cowork overview](/docs/cowork/overview) for an introduction to Cowork