# Answer when Claude asks to fetch a web page
Source: https://claude.com/docs/cowork/guide/web-links

Which links Claude fetches without asking in a Cowork task that runs on your computer, and when it asks you first.

In a Cowork task that runs on your computer, Claude can fetch a web page to read it. Claude fetches some links without asking. Before it fetches any other link, it asks you. This page describes the latest version of Claude Desktop. Earlier versions and tasks that run in the cloud can differ, and not every account has this prompt.

## Links that Claude fetches without asking

In **Manual** mode, Claude fetches these links without asking:

* **Links you type or paste**: links in the message box when you send your message, up to 100 in each message.
* **Links in a scheduled task's prompt**: the links in the task's own instructions. Claude can write or change this prompt for you, so check its links each time it does.
* **Links in a message from your phone or the web**: all the links in the text of a message that you send from another device to a task on this computer.
* **Links on a page that Claude fetched**: only links to the same site as the address that Claude fetched, and none if that address redirected to another site.
* **Web search results**: in some tasks, the pages that Claude's own web search found.

In **Skip all approvals** mode, Claude fetches any link without asking. In **Auto** mode, an automatic check reviews each fetch, and it can block the fetch or ask you. If you leave either of these modes during a task, Claude can ask again about links that it could fetch before, including links you typed.

## Links that Claude asks about

Claude asks before it fetches a link that reached the task in another way. These are examples from messages that you send on this computer:

* A link that is only in a connected document whose text is part of your message.
* A link that is only in a quote, a comment, or page data added to your message.
* A link that is only in a message that failed to send, if you send it again with **Retry**.
* A link in a message whose text an app or a web address put in the message box, even if you edited the text before you sent it.

The prompt shows the address in full. Check it before you answer, because an address can carry information from your task to the site. A site can redirect Claude to another site, and Claude doesn't ask again.

* **Allow once**: Claude fetches this link.
* **Allow all for this website**: Claude fetches this link and later links to the same host name in this task, until Claude Desktop restarts. A subdomain counts as a different website. Some prompts don't have this button.
* **Deny**: Claude doesn't fetch this link, and continues without the page.

## When Claude can't ask

When a scheduled task starts on its schedule, Claude can't ask you, even if you're at your computer. Unless the task runs in **Skip all approvals** mode, Claude doesn't fetch the link, and continues without the page. To let a scheduled task fetch a page, add the page's full address to the task's prompt. Claude can ask in a run that you start with **Run now**, and in any run after you reply in it.

## Organization settings

In some organizations, web fetch isn't available, and Claude fetches no links. An admin can also require a prompt before each fetch. **Allow all for this website** might then cover only the current link.

If your organization deploys Claude Desktop with its own model provider, the sections above don't apply. Your admin's [list of allowed hosts](/docs/third-party/claude-desktop/web-tools#web-fetch) decides which pages Claude can fetch. Your admin can instead set up a connector that fetches pages for Claude. That connector, not the list of allowed hosts, then decides which pages Claude can fetch.

## Open links in an HTML file that Claude wrote

This section is about links that you click yourself, in the preview of an HTML file. It also applies if your organization deploys Claude Desktop with its own model provider.

When you click a link to a website, Claude Desktop opens the website in your browser. For some links, Claude Desktop shows the full address and asks you first, for example if the address is very long or leads to a Claude page. Select **Open link** to open the website, or **Cancel** to stay in the file.

In a file that's in a folder on your computer, a link does nothing if the text of the file doesn't contain its address. For example, a script in the file can make the address when you click.

## Related

These pages cover related topics.

* [Network access for shell commands](/docs/cowork/guide/network-access) for the hosts that a task's shell commands can reach
* [Cowork overview](/docs/cowork/overview) for an introduction to Cowork